# CLAUDE.md

Guidance for Claude Code and other coding agents working in this repository.

## Security hardening for GitHub Actions

Workflow jobs in this repository that call Claude run with three protections.
Keep them when you add or edit a workflow.

1. **Egress-firewall runner.** The job has `runs-on: ubuntu-24.04-firewall`,
   a GitHub-hosted runner that filters the job's outbound network traffic. Do
   not move a job that calls Claude to another runner.
2. **Network allow list.** `.github/egress-firewall.yaml` lists the hosts
   those jobs may reach, besides any that GitHub's firewall allows by default.
   Keep `mode: enforce`, which is what makes the firewall block the rest. Follow
   that file's header when you add a host.
3. **Auto permission mode.** Every step that runs the Claude Code action
   (`uses: anthropics/claude-code-action`, or a local action with a
   `claude_args` input) passes `--permission-mode auto` in `claude_args`. A tool
   call that needs permission and that the allowed tools do not cover then runs
   only if Claude Code's safety review passes it. Allow only the tools the job
   needs, and keep any `--disallowedTools` list a step has. Use `claude-opus-4-6`
   or a newer model: on an older one Claude Code falls back to its default
   permission mode.

`.github/workflows/workflow-hardening.yml` fails when a job that runs the Claude
Code action or mentions `ANTHROPIC_FEDERATION_RULE_ID` breaks protection 1 or 3,
or when the allow list is missing, empty, not `mode: enforce`, or names a host
with `*`. It cannot see a job that calls Claude another way, so check new
workflows by hand too. If a job cannot meet protection 1 or 3, add it with the
reason to the matching exemption table in
`.github/scripts/check_workflow_hardening.py`. A job in `EXEMPT_FROM_AUTO_MODE`
must set no permission mode at all. Do not skip or weaken the check.

Keep each workflow's `permissions:` block minimal, and never print tokens or
environment variables in workflow logs.
